Claude Community Ambassadors

Build and lead the Claude community in your city. Host local events, bring builders together, and partner with Anthropic to shape the future of Claude.

Apply now

What you get

The Claude Community Ambassadors program gives you everything you need to create a thriving community of builders in your city.

Grow your local community

Host meetups, workshops, and hackathons that bring builders in your city together. We cover event funding, ready-to-use content, swag, and promotion through Anthropic's channels.

Build and experiment

Stay sharp and teach from experience. Run live demos, prototype ideas, and share what you know with your community. Get monthly API credits from Anthropic to power your demos.

Shape the product

Bring your community's perspective to Anthropic’s product teams. Access pre-release features and Builders Council sessions to influence what gets built.

Connect and contribute

Share what's working in your city and help shape how this program grows through a private Slack with fellow Ambassadors and the Anthropic team.

Our growing community

Claude Community Events are hosted globally by Claude Community Ambassadors. Meet others building with Claude, and keep thinking.

Learn more
Prev
Next

Our ambassadors

If you’re active in your community and want to go further with Anthropic's support, we encourage you to apply. No developer title required.

Community builders

You bring people together. You organize meetups, lead local groups, or hold a visible presence on Discord, Reddit, or X.

Technical users

You have hands-on experience with Claude Code or Claude Cowork and can help others get started and go deeper.

Claude advocates

You're genuinely excited about Claude and Anthropic's mission. You help others learn naturally and give honest feedback.

How it works

Ambassadors can be from any background and from anywhere in the world. Multiple ambassadors from the same city are welcome.

Apply now

Complete the application. Tell us about your background, your experience, and why you want to build your local Claude Community.

We review every application. Qualified candidates are invited to interview in a short screening call.

Sign our Ambassador Agreement, join the private Slack, and start planning your first event.

FAQ

No. Event sponsorship, API credits, swag, and resources and more are all provided at no cost to you.

No. You should have meaningful experience with Claude Code or Claude Cowork and a track record of community involvement, but a developer title isn't required.

No. The program is global and we actively prioritize geographic diversity. Multiple Ambassadors can operate in the same city.

The program doesn't include direct payment. Benefits include event sponsorship, API credits, networking, swag, and recognition.

Membership is ongoing as long as you're hosting events and staying engaged. If circumstances change, you can step away and reapply when you're ready.

Yes, in most cases. We ask that you're not also an ambassador for a company whose core business competes with Anthropic's. If unsure, mention it in your application and we'll follow up.

Yes! We encourage you to share it on social media, your resume, and LinkedIn.

Prev
Next

Ready to grow your city’s Claude Community?

Applications are open. If you’re a builder who brings people together, we’d love to hear from you.

Apply now